# Operations Plugin

A business operations plugin primarily designed for [Cowork](https://claude.com/product/cowork), Anthropic's agentic desktop application — though it also works in Claude Code. Helps with vendor management, process documentation, change management, capacity planning, compliance tracking, and resource planning. Works with any ops team — standalone with your input, supercharged when you connect your ITSM, project tracker, and other tools.

## Installation

```bash
claude plugin marketplace add anthropics/knowledge-work-plugins
claude plugin install operations@knowledge-work-plugins
```

## Commands

Explicit workflows you invoke with a slash command:

| Command | Description |
|---|---|
| `/vendor-review` | Evaluate a vendor — cost analysis, risk assessment, contract summary, and renewal recommendation |
| `/process-doc` | Document a business process — flowcharts, RACI matrices, SOPs, and runbooks |
| `/change-request` | Create a change management request — impact analysis, rollback plan, approval routing |
| `/capacity-plan` | Plan resource capacity — workload analysis, headcount modeling, utilization forecasting |
| `/status-report` | Generate a status report — project updates, KPIs, risks, and action items for leadership |
| `/runbook` | Create or update an operational runbook — step-by-step procedures for recurring tasks |

All commands work **standalone** (provide context and details) and get **supercharged** with MCP connectors.

## Skills

Domain knowledge Claude uses automatically when relevant:

| Skill | Description |
|---|---|
| `vendor-management` | Evaluate, compare, and manage vendor relationships — contracts, performance, risk |
| `process-optimization` | Analyze and improve business processes — identify bottlenecks, reduce waste, streamline workflows |
| `change-management` | Plan and execute organizational or technical changes — communication, training, adoption |
| `risk-assessment` | Identify, assess, and mitigate operational risks — risk registers, impact analysis, controls |
| `compliance-tracking` | Track compliance requirements — audits, certifications, regulatory deadlines, policy adherence |
| `resource-planning` | Plan and optimize resource allocation — capacity, utilization, forecasting, budget |

## Example Workflows

### Evaluating a Vendor

```
/vendor-review
```

Provide the vendor name, contract details, or upload a proposal. Get a structured evaluation with cost analysis, risk flags, and a recommendation.

### Documenting a Process

```
/process-doc employee offboarding
```

Describe the process or walk me through it. Get a complete SOP with flowchart, RACI matrix, and step-by-step procedures.

### Submitting a Change Request

```
/change-request
```

Describe the change. Get an impact analysis, risk assessment, rollback plan, and communication template ready for approval.

### Planning Capacity

```
/capacity-plan
```

Upload team data or describe your resources. Get utilization analysis, bottleneck identification, and headcount recommendations.

### Leadership Status Report

```
/status-report
```

I'll pull updates from your connected tools (or ask you for input) and generate a polished status report with KPIs, risks, and next steps.

### Creating a Runbook

```
/runbook monthly close process
```

Walk me through the process once. I'll document it as a repeatable runbook with checklists, troubleshooting, and escalation paths.

## Standalone + Supercharged

Every command and skill works without any integrations:

| What You Can Do | Standalone | Supercharged With |
|-----------------|------------|-------------------|
| Vendor reviews | Provide details, upload proposals | Procurement, Knowledge base |
| Process documentation | Describe the process | Knowledge base (existing docs) |
| Change requests | Describe the change | ITSM, Project tracker |
| Capacity planning | Upload data, describe team | Project tracker (workload data) |
| Status reports | Provide updates manually | Project tracker, Chat, Calendar |
| Runbooks | Walk through the process | Knowledge base, ITSM |

## MCP Integrations

> If you see unfamiliar placeholders or need to check which tools are connected, see [CONNECTORS.md](CONNECTORS.md).

Connect your tools for a richer experience:

| Category | Examples | What It Enables |
|---|---|---|
| **ITSM** | ServiceNow, Zendesk | Ticket management, change requests, incident tracking |
| **Project tracker** | Asana, Jira, monday.com | Project status, resource allocation, task tracking |
| **Knowledge base** | Notion, Confluence | Process docs, runbooks, policies |
| **Chat** | Slack, Teams | Team coordination, approvals, status updates |
| **Calendar** | Google Calendar, Microsoft 365 | Meeting scheduling, deadline tracking |
| **Email** | Gmail, Microsoft 365 | Vendor communications, approvals |

See [CONNECTORS.md](CONNECTORS.md) for the full list of supported integrations.

## Settings

Create a local settings file at `operations/.claude/settings.local.json` to personalize:

```json
{
  "company": "Your Company",
  "team": "Operations",
  "reportingCadence": "weekly",
  "approvalChain": ["Manager", "Director", "VP"],
  "complianceFrameworks": ["SOC 2", "ISO 27001"],
  "fiscalYearStart": "January"
}
```

The plugin will ask you for this information interactively if it's not configured.
